---
title: Claude API calls that fail from limited sandboxes
url: https://platform.claude.com/docs/en/managed-agents/limited-sandbox-api-calls/rejected-calls
description: The Claude API calls that fail from limited cloud sandboxes, their errors, when the errors apply, and related calls that are not affected.
featureMetadata:
  topic:
    title: Managed Agents
    url: https://platform.claude.com/docs/en/managed-agents/overview
  status: beta
  betaHeader: managed-agents-2026-04-01
---

The calls in the following tables fail from a `limited` cloud sandbox. The tables do not list every call that the API rejects. [How the Claude API restrictions work](https://platform.claude.com/docs/en/managed-agents/limited-sandbox-api-calls#how-the-claude-api-restrictions-work) defines the session’s organization and another organization.

## When the errors apply

Before December 14, 2026, only the errors marked “already fails” apply. The other errors reach sandboxes in stages from that date, so move a listed call even if it still works.

## Calls that fail with a key from any organization

Where a cell lists two errors, the call can return either one.

| What the call does | Error with a key from the session’s organization | Error with a key from another organization |
| ----- | ----- | ----- |
| Redeems a [fallback credit](https://platform.claude.com/docs/en/build-with-claude/fallback-credit) (some Messages API requests) | 400 | 400 or 403 |
| Creates or updates agents, sessions, environments, or [deployments](https://platform.claude.com/docs/en/managed-agents/scheduled-deployments) | 400 | 400 or 403 |
| Sends session events, or runs or unpauses a deployment | 400 | 400 or 403 |
| [Adds a file](https://platform.claude.com/docs/en/managed-agents/files#managing-files-on-a-running-session) to a session or [rotates a repository’s token](https://platform.claude.com/docs/en/managed-agents/github#managing-repositories-on-a-running-session) | 400 | 400 or 403 |
| Creates or updates an `mcp_oauth` [vault credential](https://platform.claude.com/docs/en/managed-agents/vaults) and includes a `refresh` (csharp, go: `Refresh`) block | 403 (already fails) | 403 (already fails) |
| Creates an `mcp_oauth` or `static_bearer` vault credential or updates its `auth` (csharp, go: `Auth`), with no `refresh` (csharp, go: `Refresh`) block | 403 (starts at a later date) | 403 |
| Creates an `environment_variable` vault credential or updates its `auth` (csharp, go: `Auth`) | 403 (starts at a later date) | 403 |
| Creates or updates a vault, or creates or updates a vault credential in any other way, such as a change to only its `display_name` (java, php: `displayName`; csharp, go: `DisplayName`) or `metadata` (csharp, go: `Metadata`) | 403 (starts at a later date) | 403 |
| [Validates an `mcp_oauth` vault credential](https://platform.claude.com/docs/en/managed-agents/vaults#diagnose-an-o-auth-refresh-failure) | 400 (already fails) | 400 or 403 (already fails) |
| Creates, updates, or deletes [memory stores](https://platform.claude.com/docs/en/managed-agents/memory) or memories, archives a memory store, or redacts a memory version | 403 (already fails) | 403 (already fails) |

## Calls that fail with a key from another organization

These calls also fail when another organization owns the key. “Other” means calls that no earlier row lists.

| Call from the sandbox | Error |
| ----- | ----- |
| File upload and download requests | 404 |
| Other Files API requests, and Messages API, Message Batches API, Models API, and similar requests | 403 |
| Other requests for agents, sessions, environments, or deployments, including reads | 403 |
| Requests that read or archive vaults or vault credentials | 403 |
| Requests that read memory stores, memories, or memory versions | 403 |
| Requests that [trigger a Claude Code routine](https://platform.claude.com/docs/en/api/claude-code/routines-fire) (the routine’s token counts as the key), even if you trust the organization | 403 |

## Calls that these errors do not affect

With a key from the session’s organization, the calls that the errors in the tables do not affect include:

* Requests that read or archive agents, sessions, environments, or deployments
* Requests that delete sessions or environments
* Requests that read or delete session resources
* Requests that read, archive, or delete vaults or vault credentials

<Warning>
  From the sandbox, do not archive or delete a vault or a vault credential to replace it. After that call, the credential, or each credential in the vault, can’t be used again, and creating the replacement [can fail with any key](https://platform.claude.com/docs/en/managed-agents/limited-sandbox-api-calls/rejected-calls#calls-that-fail-with-a-key-from-any-organization). Make both calls from your own machine, CI, or servers.
</Warning>

The memory store rows in the tables apply only to Claude API calls. The agent can still read and write files in the memory stores mounted under `/mnt/memory/`, as each store’s access mode allows. For how mounts work, see [How the agent accesses memory](https://platform.claude.com/docs/en/managed-agents/memory#how-the-agent-accesses-memory).

## Credentials other than API keys

The result for the calls in the tables depends on the kind of credential:

* **Claude API access tokens:** These fail in the same cases as API keys.
* **Self-hosted worker credentials:** A [self-hosted worker](https://platform.claude.com/docs/en/managed-agents/self-hosted-sandboxes-workers) that runs inside a `limited` cloud sandbox sends its tool results as session events. These calls fail as the session events row of [Calls that fail with a key from any organization](https://platform.claude.com/docs/en/managed-agents/limited-sandbox-api-calls/rejected-calls#calls-that-fail-with-a-key-from-any-organization) shows.
* **Other Claude credentials from another organization:** These also fail on every call in the tables.

## More on Claude API restrictions

<CardGroup cols={3}>
  <Card title="Claude API restrictions in limited sandboxes" icon="shield" href="https://platform.claude.com/docs/en/managed-agents/limited-sandbox-api-calls">
    Check whether the restrictions affect your sandbox code
  </Card>

  <Card title="Move Claude API calls out of limited sandboxes" icon="arrow-right" href="https://platform.claude.com/docs/en/managed-agents/limited-sandbox-api-calls/migration">
    Find the calls in your sandbox code and move them
  </Card>

  <Card title="Troubleshoot Claude API calls from limited sandboxes" icon="wrench" href="https://platform.claude.com/docs/en/managed-agents/limited-sandbox-api-calls/troubleshooting">
    Match an error to its cause and fix
  </Card>
</CardGroup>