---
title: Move Claude API calls out of limited sandboxes
url: https://platform.claude.com/docs/en/managed-agents/limited-sandbox-api-calls/migration
description: Find the keys and Claude API calls in your limited cloud sandboxes, move the calls out, and remove other organizations' keys.
featureMetadata:
  topic:
    title: Managed Agents
    url: https://platform.claude.com/docs/en/managed-agents/overview
  status: beta
  betaHeader: managed-agents-2026-04-01
---

## Who needs to migrate

Follow these steps if code in your `limited` cloud sandbox calls the Claude API, which rejects some of those calls. Before December 14, 2026, it accepts many of the [Claude API calls that fail from limited sandboxes](https://platform.claude.com/docs/en/managed-agents/limited-sandbox-api-calls/rejected-calls), so move them before that date.

Include Claude API access tokens and other Claude credentials when you follow the steps. [Credentials other than API keys](https://platform.claude.com/docs/en/managed-agents/limited-sandbox-api-calls/rejected-calls#credentials-other-than-api-keys) can also fail on the listed calls.

## Find and move the calls

<Steps>
  <Step title="Find the keys and the code that uses them">
    Search the files, repositories, agent prompts, and deployments that your sessions use:

    | Credential | Search for |
    | ----- | ----- |
    | API keys and Claude Code routine tokens | `ANTHROPIC_API_KEY`, `sk-ant-`, `claude_code/routines` |
    | Claude API access tokens | `ANTHROPIC_AUTH_TOKEN`, `ANTHROPIC_PROFILE`, `fdrl_` |
    | Self-hosted worker credentials | `ANTHROPIC_ENVIRONMENT_KEY`, `ANTHROPIC_WORK_SECRET` |

    For where the SDK reads access tokens, see [Credential precedence](https://platform.claude.com/docs/en/manage-claude/wif-reference#credential-precedence).

    Also, check your [vault credentials](https://platform.claude.com/docs/en/managed-agents/vaults) for API keys from any Claude organization. Then, find the code that calls the Claude API from the sandbox with each key.
  </Step>

  <Step title="Check which organization owns each key">
    <Warning>
      Do not test a token that your code sends to a `/v1/claude_code/routines/` URL. It is a Claude Code routine token, and a valid request starts a run.
    </Warning>

    Find the ID of the organization that owns each key:

    * **A routine token:** It belongs to the claude.ai organization that owns the routine. Switch to that organization and find the **Organization ID** in [claude.ai > Settings > Account](https://claude.ai/settings/account), or ask the routine’s owner.
    * **Any other key:** Call the Claude API from outside the sandbox and read the `anthropic-organization-id` [response header](https://platform.claude.com/docs/en/api/overview#response-headers).

    In the Claude Console, find the **Organization ID** of the session’s organization, which is the one that runs the session, in [Organization settings](https://platform.claude.com/settings/organization). If the two values differ, another organization owns the key, unless it’s one of your [trusted organizations](https://platform.claude.com/docs/en/managed-agents/limited-sandbox-api-calls/migration#trust-another-organization). A routine token from a trusted organization still counts as another organization’s key.
  </Step>

  <Step title="List the calls to move">
    Include these calls from the sandbox, even if they still work:

    * Each call that uses another organization’s key
    * Each call in [Calls that fail with a key from any organization](https://platform.claude.com/docs/en/managed-agents/limited-sandbox-api-calls/rejected-calls#calls-that-fail-with-a-key-from-any-organization)
  </Step>

  <Step title="Move the calls out of the sandbox">
    <Warning>
      Do not replace another organization’s key with an API key or access token from the session’s organization. The agent’s tool settings, approvals, and budget do not apply to calls that sandbox code makes with such a credential.
    </Warning>

    How you replace a call depends on what it does:

    * **Calls whose result the agent needs during the session:** Make them from a narrow [custom tool](https://platform.claude.com/docs/en/managed-agents/tools#custom-tools) that your application runs and whose input it checks. For more on such tools, see the security guide’s [Keep untrusted input away from powerful tools](https://platform.claude.com/docs/en/managed-agents/secure-deployment#keep-untrusted-input-away-from-powerful-tools) section.
    * **Calls that pass work between agents:** You can use [multiagent orchestration](https://platform.claude.com/docs/en/managed-agents/multiagent-orchestration#how-it-works) instead if the agents can run in the session’s organization and safely share one sandbox, its files, and its vault credentials. Otherwise, use another option in this list.
    * **Calls from a self-hosted worker:** Run the [self-hosted worker](https://platform.claude.com/docs/en/managed-agents/self-hosted-sandboxes-workers) on your own infrastructure.
    * **All other calls, including calls that save vault credentials:** Make them from your own machine, CI, or servers. From the sandbox, do not archive or delete a vault or a vault credential to replace it. If that call succeeds, the old vault credential can’t be used again, even if the call that saves its replacement fails.

    If you can’t move a call, check whether you can [trust the organization that owns its credential](https://platform.claude.com/docs/en/managed-agents/limited-sandbox-api-calls/migration#trust-another-organization) instead.
  </Step>

  <Step title="Remove other organizations’ keys">
    From the places you checked in step 1, remove each API key that another organization owns.
  </Step>

  <Step title="Check the result">
    Repeat the search from step 1. Confirm that no sandbox code makes a call from your list and that no other organization’s API key remains.
  </Step>
</Steps>

## Trust another organization

If sandbox code has to use another organization’s credentials, you can add that organization to your list of trusted organizations. Its access tokens and API keys then work in your sandboxes, as those from the session’s organization do. You still have to move these calls:

* [Calls that fail with a key from any organization](https://platform.claude.com/docs/en/managed-agents/limited-sandbox-api-calls/rejected-calls#calls-that-fail-with-a-key-from-any-organization)
* Calls that [trigger a Claude Code routine](https://platform.claude.com/docs/en/api/claude-code/routines-fire) in another organization, including a trusted one

The list isn’t available if any of these applies to the session’s organization, so move the calls instead:

* It has [HIPAA readiness](https://platform.claude.com/docs/en/manage-claude/api-and-data-retention#hipaa-readiness) turned on.
* It’s on [Claude Platform on AWS](https://platform.claude.com/docs/en/build-with-claude/claude-platform-on-aws).
* It’s on [Claude Models on Google Cloud (Anthropic managed)](https://platform.claude.com/docs/en/build-with-claude/claude-models-on-google-cloud/anthropic-managed).
* It belongs to a K-12 school or district.

<Warning>
  Malicious code in a sandbox can send your data to a trusted organization. Add only organizations that you trust with everything in your sandboxes.
</Warning>

Calls with a trusted organization’s credentials follow that organization’s data retention, encryption, and region settings. The agent’s tool settings, approvals, and budget don’t apply to them.

Someone with the [admin role](https://platform.claude.com/docs/en/manage-claude/admin-api#organization-roles-and-permissions) in the session’s organization adds an organization as follows. The other organization doesn’t have to do anything.

1. Find the ID of the organization that owns the credential, as in step 2 of [Find and move the calls](https://platform.claude.com/docs/en/managed-agents/limited-sandbox-api-calls/migration#find-and-move-the-calls).
2. On the [Security](https://platform.claude.com/settings/security) page in the Claude Console, add the ID under **Trusted organizations for sandboxes**. You can add up to 20.
3. Start a new session. Sandboxes that are already running don’t get the change.

## Remove the session organization’s keys

The steps leave keys from the session’s organization and your trusted organizations in place. As a separate job, move their remaining calls out and remove these keys too, even if they are in a vault. For the reasons, see the security guide’s [Keep credentials in vaults](https://platform.claude.com/docs/en/managed-agents/secure-deployment#keep-credentials-in-vaults) section.

## More on Claude API restrictions

<CardGroup cols={3}>
  <Card title="Claude API restrictions in limited sandboxes" icon="shield" href="https://platform.claude.com/docs/en/managed-agents/limited-sandbox-api-calls">
    Check whether the restrictions affect your sandbox code
  </Card>

  <Card title="Troubleshoot Claude API calls from limited sandboxes" icon="wrench" href="https://platform.claude.com/docs/en/managed-agents/limited-sandbox-api-calls/troubleshooting">
    Match an error to its cause and fix
  </Card>

  <Card title="Claude API calls that fail from limited sandboxes" icon="list" href="https://platform.claude.com/docs/en/managed-agents/limited-sandbox-api-calls/rejected-calls">
    Look up calls that fail, their errors, and when the errors apply
  </Card>
</CardGroup>